# Ask Claude in the admin portal
Source: https://claude.com/docs/government/ask-claude

Ask Claude answers administrators' questions in the Claude for Government admin portal. See what it reads, what is kept, and how it drafts a support case.

> **Who this is for:** Organization owners, tenant administrators, and reviewers who assess what Ask Claude reads.

Ask Claude is a panel in the admin portal where you ask Claude about Claude for Government and about your own deployment, such as what a setting does or which members are near a usage limit. Claude can read parts of your deployment and can't change anything. Asking Claude in this panel doesn't use your organization's credits.

The **Ask Claude** button is at the top of the [organization admin](/docs/government/org-admin/overview) and [tenant](/docs/government/tenant-admin/overview) views. If you don't see it, or want Ask Claude turned off for your agency, contact your Anthropic representative.

## Draft a support case

When **Draft a support case** appears under an answer, click it to have Claude write a case for Anthropic support. Ask Claude doesn't send the draft to support. To send it, click **Copy and open Support** and paste it into Anthropic's support chat, which is outside the Claude for Government FedRAMP High boundary.

The draft can include what Claude read from the portal, with `[email address]` in place of each email address that you didn't type.

## What Ask Claude reads

Claude answers from Anthropic's documentation and from your deployment's data:

* **For every administrator**: Claude is given your role and the open organization's name and saved settings with every question. When a question calls for more, Claude reads that organization's members and their access, seat tiers and their names, seats, usage, limits, credits, and [**Readiness**](/docs/government/org-admin/readiness) steps.
* **For tenant administrators, in either view**: Claude is also given your organizations' names, the tenant's saved settings, and other organizations' settings where they differ from the tenant's. It can read the same data for any of your organizations, usage totals across them (deactivated ones included), and summaries of the tenant's **Identity and access**, **Seats**, **Billing**, **Readiness**, and **Admins** pages. Those summaries include the names of billing accounts.

These limits apply to every question:

* A question can't point Claude at an organization that you don't administer, or at another tenant
* Claude isn't given email addresses. The service replaces each one, including any that you type, with a stand-in, and shows you the real address in the answer. Other words that you type, such as a name or an address spelled out in words, are sent as typed
* For a list or free text that you type into a setting, Claude is given how much is saved, such as "2 hosts", and not what is saved
* Claude isn't given tokens, keys, or values that the portal masks
* While the [**Organization Analytics connector**](/docs/government/config/settings#organization-analytics-connector) setting is off and [locked](/docs/government/config/overview#locks) at the tenant level, Claude isn't given usage or credit reports, though it can still tell that a limit has been reached. If the setting is off but not locked, Claude can still read those reports

## Where questions go and what is kept

Each question in Ask Claude, with the conversation so far and what Claude reads for it, goes to a model endpoint inside the Claude for Government FedRAMP High boundary. Anthropic chooses the model. The models that your seat tiers allow don't limit that choice.

The Claude for Government service records who asked, when, which kinds of data Claude read, and counts such as tokens used. It doesn't log or keep the questions, the answers, or the data that Claude read. For what Anthropic keeps from model requests, see [Data storage and retention](/docs/government/security/security-and-data-handling#data-storage-and-retention).

Your browser tab holds the conversation until you reload the page or click **Start over**.