# Claude for Government changelog
Source: https://claude.com/docs/government/changelog

Release notes for Claude for Government

For changes to the apps themselves, see the [Claude Desktop changelog](/docs/cowork/changelog), its [configuration changelog](/docs/third-party/claude-desktop/configuration-changelog), and the [Claude Code changelog](https://code.claude.com/docs/en/changelog).

**2026.12.22.1**

* Added [warnings](/docs/government/account/usage#usage-limit-warnings) in Chat, Cowork, and Code when a member nears their 5-hour or 7-day usage limit, on Claude Desktop 19.56994.0 or later.

**2026.12.16.1**

* (breaking) Changed some names in the [CSV exports](/docs/government/org-admin/analytics#csv-exports) of an organization's **Analytics** page. In the **Credit burndown** file, `spend_usd` is now `account_spend_usd`. In `export_info.csv`, `credit_from` and `credit_to` are now `credit_burndown_from` and `credit_burndown_to`. The **Credit top-ups** download now has one date in its file name instead of a range.
* Changed the **Credit top-ups** export to no longer stop at the last 30 or 90 days.
* Removed empty credit files from the **Download** menu and its ZIP archive on an organization's **Analytics** page.
* Changed the credit burndown and days remaining on an organization's **Analytics** page to count the spend of all active organizations on its billing account.
* Fixed the **Credit burndown** and **Credit top-ups** downloads coming out empty for tenant administrators when organizations share a billing account.
* Added a [**Breakdown**](/docs/government/org-admin/analytics#breakdown-by-member-product-or-model) tab, in beta, to an organization's **Analytics** page, which shows usage and estimated spend by member, product, or model for up to 31 days at a time.
* Fixed one cause of large chats failing on slow connections.
* Fixed several Admin Console messages that showed internal error text, such as when you remove a routing rule that someone else already removed.
* Changed the tenant portal's **Analytics** page to show one table at a time, which you choose under **Group by**.
* Added usage and estimated spend by member and by day to the tenant portal's [**Analytics**](/docs/government/tenant-admin/analytics) page, for ranges of up to 31 days.
* Changed the organization selector on the tenant portal's **Analytics** page to take effect when you click **Apply**. It no longer selects all of a billing account's organizations in one step.
* Added [tenant usage keys](/docs/government/tenant-admin/usage-keys), in beta, with which a script can read usage and estimated cost across organizations in your tenant through the Analytics API, as one total or by organization. They need the new [**Tenant usage keys**](/docs/government/config/settings#tenant-usage-keys) setting, which is off by default.
* Changed the name of the tenant portal's **Compliance API keys** page to **Admin API keys** where tenant usage keys are available. You now choose what each new key there can read.
* Added an **Allow for this task** option to approvals for the [Microsoft 365 connector](/docs/government/connectors/microsoft-365) in Chat and Cowork outside Auto mode, on Claude Desktop 19.28495.0 or later. It lets Claude take the same kind of action, such as deleting files, for the rest of the task without asking again. Claude still asks each time before it sends email or Teams messages, or changes calendar events or automatic replies.
* Changed [**Inline visualizations**](/docs/government/config/settings#inline-visualizations) to also cover the charts that Claude draws in Code on macOS and Linux, starting with Claude Desktop 19.28495.0.
* Changed Chat and Cowork to run a safety check on shell commands even when Auto mode is off, on Claude Desktop 19.28495.0 or later. Claude skips a command that the check flags.
* Improved the Admin Console's lists of seat tiers and directory groups. Long dropdowns now have a search box, and the tiers and groups that your organization uses come first. On the [**Tiers**](/docs/government/org-admin/seat-tiers) page, a switch below the list shows the tiers that your organization has no seats on.
* Improved sending large chats on slow connections with Claude Code 2.1.340 or later, except where it is set up to use a web proxy or custom certificates.

**2026.12.11.2**

* Fixed the connector wizard saying during [tool discovery](/docs/government/connectors/overview#tool-discovery) that the sign-in window had closed while you were still signing in.

**2026.12.11.1**

* Added a view of the lines and words that change in [**Organization instructions**](/docs/government/config/settings#organization-instructions) on the **Config** page, shown while you edit and in [**Preview impact**](/docs/government/config/overview#previewing-impact).
* Added a warning to [**Preview routing**](/docs/government/tenant-admin/identity-and-access#preview-routing) on the tenant portal's **Identity and access** page when an address has no active synced user for provisioning rules to match.
* Added **Input tokens** and **Output tokens** columns to the tables on the tenant portal's **Analytics** page.

**2026.12.09.1**

* Added the [**Inline visualizations**](/docs/government/config/settings#inline-visualizations) setting under **Config > Product availability**, off by default. It lets Claude draw charts, diagrams, and question forms. Claude Desktop 18.57950 and earlier versions don't draw them.
* Added [**SharePoint lists and page publishing** and **Sharing links**](/docs/government/connectors/microsoft-365#optional-tools) to the **Microsoft 365** card under **Config > Integrations**, off by default. Claude Desktop 18.57950 and earlier versions don't have these tools.
* Changed the Claude for Government service to record the Claude Desktop version, operating system, and installer type that each member runs, and to count them by organization. It also counts the names, but not the values, of any device settings that the app reports.
* Fixed a new [Admin API key](/docs/government/org-admin/admin-api-keys#create-a-key) disappearing when a tenant administrator chose another organization in a second browser tab.
* Fixed the **Final value** column hiding the setting names under [**Compare config across levels**](/docs/government/config/overview#comparing-settings-across-levels) at high zoom, in narrow windows, and with long banner text.

**2026.12.07.1**

* Added [**Ask Claude**](/docs/government/ask-claude) to the Admin Console, where administrators can ask Claude about settings, members, usage, and credits, and have it draft a support case.
* Added each member's **Joined** date and a **Newest** sort to an organization's **Users** page, and a **New members** count and daily chart to its **Analytics** page.
* Changed the **Add plugins** dialog to ask before an upload removes plugins, and to say why it can't upload a dropped folder or a file that changed after you chose it.
* Changed the **Plugins** card to show when an organization has its own copy of a tenant's plugin, or its own settings for it.
* Changed the Admin Console's message for an expired session to offer **Sign in again**, which opens sign-in in a new tab, so the page keeps what you typed.
* Changed open Admin Console tabs to reload after a different account signs in on the same browser.

**2026.12.04.1**

* Added the **Keep awake**, **Sharing files open in other apps**, and **Screenshots of the screen and other apps** settings under [**Config > Product availability**](/docs/government/config/settings#product-availability), on by default. Turn them off to stop Claude Desktop from keeping computers awake (2.7032.0 or later), or from offering other apps' files and screenshots in Quick Entry, the message box that opens over other apps on Mac (3.6556.1 or later).
* Changed new organizations to start with the [Claude for Government Web import](/docs/government/desktop/import) turned on in tenants that already use it, unless the tenant's members came from more than one organization in the web app. If members aren't offered the import, ask Anthropic to turn it on.
* Changed the tenant portal's **Analytics** page to show the last 30 days of usage when you open it from the menu.
* Fixed connector widgets (the interactive pages that some connectors show) failing to use tools made only for them. The Admin Console now marks these tools **Widget tool** under [**Tool policy**](/docs/government/connectors/overview#tool-policy) when it discovers them. While a marked tool is switched on, widgets can use it without asking members. Tools you saved earlier aren't marked, so widgets still can't use them. To let a widget use one, remove its row from **Tool policy**, since widgets can use any tool that isn't listed there.

**2026.12.02.1**

* (breaking) Changed the **Plugins** card to refuse more files in a [skill that you add on its own](/docs/government/config/plugins-and-connectors#distribute-skills): files with more kinds of invisible text, or with a carriage return that has no line feed after it, as in old Mac line endings. Skills you already added stay as they are.
* Changed browser sign-in for the Admin Console and account pages. After this release, anyone with an older browser session signs in again once, and a tenant administrator who had switched to another organization selects it again once.
* Added a warning on the [**Group mappings**](/docs/government/org-admin/provisioning#group-to-seat-tier) page when you map a group to a seat tier that has fewer free seats than the group has members.
* Added warnings on the **Config** page when a [**Telemetry endpoint**](/docs/government/config/settings#telemetry-endpoint) ends in `/v1/logs`, `/v1/metrics`, or `/v1/traces`, or when an [**Allowed workspace folders**](/docs/government/config/settings#allowed-workspace-folders) entry doesn't start with `~`, `/`, a drive letter, or a folder variable such as `%OneDrive%`. The value still saves, and values saved earlier show the warning too.
* Added an [**Analytics**](/docs/government/tenant-admin/analytics) page, in beta, to the tenant portal that shows usage for every organization in the tenant and estimated spend on self-managed seat tiers, with totals for the organizations you select and CSV downloads.
* Changed the default page size of the [Analytics API](/docs/government/org-admin/analytics-api). A request that sends no `limit` now gets up to 1,000 rows a page instead of 20.
* Changed the **Finish** step of the tenant setup wizard to name the organizations with steps left.
* Changed the **Tiers** and **Users** pages to show a self-managed seat tier's spend limits in full, such as \$1,250 in place of \$1.3K.
* Changed the confirmation for revoking an API key to show the key's last four characters.
* Changed the **Connectors** card to ask for the headers again when you change the server URL of a connector that uses **Header (shared secret)**.
* Fixed the **Add connector** dialog turning tools you had switched off back on when it discovered tools again.
* Fixed the tenant **Config** page saying that organizations can override time limits and product switches that they can only tighten or turn off.
* Fixed the tenant **Config** page saying that organizations can override **Compliance API** and **Let organizations manage their own seat tiers**, which only the tenant can set.
* Fixed the **Add connector** and **Add plugins** dialogs hiding why a button was unavailable.
* Fixed the **Config** page cutting off group names, opening a different section when you chose a group, and refusing a **Telemetry endpoint** pasted with a space.
* Fixed the **Products** step of the setup wizards showing a product as on after you switched it on, although your tenant kept it off. The step now says when your tenant or Anthropic locked a product or turned it off.
* Fixed **Refresh** on the tenant **Readiness** page not updating an organization's open checklist.
* Fixed typed single sign-on values being lost when you switched between the **OIDC** and **SAML** tabs.
* Fixed a **Page not found** error when you switched organizations on a seat tier's page. The **Tiers** list now opens.
* Fixed **Download** on the **Analytics** page saving the previous time window's figures while a new window was loading.
* Fixed the **Analytics** page hiding its time windows after a failed load.
* Fixed the **Users** page showing old rows after you cleared a search or filter.
* Fixed a new API key missing from its list when you left the page without clicking **Done** and went back.
* Fixed an organization's **Billing** page saying it spends from a shared billing account when it has only Anthropic-managed seat tiers.
* Fixed several sections of the Admin Console, such as **Plugins** and **Connectors**, offering **Try again** after your session ended. They now say to reload the page.
* Fixed a held key sending the same change more than once in the Admin Console. Holding an arrow key on a reorder handle now moves the item one place.
* Fixed the Tab key sometimes returning to the button you pressed just after a save.
* Fixed screen readers in Chrome and Edge reaching the page behind the confirmation dialog after a **Move** choice on the **Identity and access** page.
* Fixed the [Analytics API](/docs/government/org-admin/analytics-api) and [Compliance API](/docs/government/org-admin/compliance-api) returning a server error for a time that falls outside the years 0001 to 9999 in UTC. They now return `400`.
* Fixed long lists on the **User email addresses** page losing the separator you chose after you opened a list and went back.

**2026.11.30.1**

* Fixed many Admin Console pages showing an error page, and losing what you typed, when a save failed or got no clear answer.
* Fixed Admin Console dialogs sending their action when a key or click landed as they closed, including just after **Cancel**.
* Fixed the **Config** page showing some saved settings as in effect when no app receives them. They now show **Not in effect**, and what members get doesn't change.
* Fixed Admin Console tables that scroll sideways cutting off a number at their edge. In Chrome and Edge, the number now appears once you scroll it fully into view.
* Fixed the **Add plugins** dialog losing keyboard focus between steps and screen readers skipping its warnings.
* Fixed one cause of occasional errors from the [Analytics API](/docs/government/org-admin/analytics-api) and [Compliance API](/docs/government/org-admin/compliance-api) that went away on a retry.

**2026.11.24.1**

* (breaking) Changed the old Compliance API address of Claude for Government Web to return a `410` error in place of an empty list of events. If your SIEM or log tool still calls it, move the tool to the current [Compliance API](/docs/government/org-admin/compliance-api) with a new key.
* (breaking) Changed [**Block automatic updates**](/docs/government/config/settings#block-automatic-updates) to also cover the Claude Code command-line tool, in organizations whose **Config** page has a **Claude Code** section. Where the setting is on, `claude update` and `claude install` now install nothing, so [distribute new versions with a package manager](/docs/government/deploy-claude-code/configure).
* (breaking) Changed the Claude Code command-line tool for organizations whose **Config** page has no **Claude Code** section. After sign-in, it no longer contacts `api.anthropic.com` before it fetches a web page. It also stops running [helper commands such as `proxyAuthHelper`](/docs/government/deploy-claude-code/configure#things-to-know), and ignores keys such as `permissions.defaultMode`, `modelPicker`, and `policyHelper` in your devices' managed settings.
* Changed the default [**Session idle timeout**](/docs/government/config/settings#session-idle-timeout) from 24 hours to 12 hours. An existing tenant that was on the default keeps 24 hours as a saved value until an administrator changes it or selects **Reset to default**, which now gives 12 hours. The Compliance API shows that saved value as a change by Anthropic.
* Added a [warning before a browser session ends](/docs/government/account/sessions#how-long-sessions-last) in the Admin Console and account pages, with a **Stay signed in** button when the idle timeout is near. Signing in again now returns you to the same page.
* Changed the **Config** page to show the Design and Slides settings together in a new **Artifact types** group, under **Product availability**.
* Added [**Block nonessential services**](/docs/government/config/settings), a Config page setting that is off by default: when it is on, Claude Desktop goes without optional features such as connector widgets, connector and website icons, and some file previews.
* Added [skill uploads](/docs/government/config/plugins-and-connectors) to the **Plugins** card: an administrator can add one skill from a `.skill` file or a zip of its folder.
* Added **Deactivate** and **Reactivate** to the menu on each card of the [**Users**](/docs/government/org-admin/users#deactivated-users) page, for accounts that your directory doesn't manage.
* Added [emails from Anthropic](/docs/government/tenant-admin/admins) to administrators about service incidents and product updates, with **Claude for Government** as the sender.
* Added emails to [tenant administrators](/docs/government/tenant-admin/admins) when directory sync (SCIM) changes the address of a tenant administrator or Primary Owner, or turns a tenant administrator's account off or on.
* Added a **Needs replacing** mark on the [**Identity and access**](/docs/government/tenant-admin/identity-and-access#connect-your-directory) page for SCIM tokens whose creator is no longer an active tenant administrator.
* Changed the [**User email addresses**](/docs/government/org-admin/users#copy-user-email-addresses) page for an organization or tenant with more than 5,000 addresses: long lists now have an **Open** link to a plain text page in place of **Copy** buttons.
* Changed several refused sign-ins that showed raw error text in the browser: each now shows a page, or the sign-in form with a message, that says what to do next.
* Changed a setting that Claude for Government sends to Claude Desktop 7.37095.0 or later, so an app that is open during this release may ask once for a restart.
* Improved keyboard use of the Admin Console: keyboard focus is easier to see. In Windows contrast themes, the console also shows which option, tab, or menu row is selected and whether a switch is on, and text boxes on the sign-in pages show focus.
* Improved two messages in the Admin Console: a setup step that waits on Anthropic now says how to follow up, and the **Seats** page points to the **Billing** page when a seat tier is full.

**2026.11.19.1**

* (breaking) Changed the [Compliance API](/docs/government/org-admin/compliance-api#query-parameters) to honor the `order` parameter, which it ignored before. With `order=asc`, events come oldest first and `after_id` pages toward newer events. A value other than `asc` or `desc` returns a `400`.
* (breaking) Removed a few undocumented admin routes. The Admin Console and the documented APIs work as before. If a script that calls an undocumented route stops working, contact your Anthropic representative.
* Fixed two problems with project files in the import from Claude for Government Web: some files with the same or similar names were left out, and Claude couldn't open some Word and PDF documents. In imports from now on, a file with a clashing name gets a number, such as `notes-2.md`, and a document that the web app kept only as text arrives as a text file, such as `Policy.docx.txt`.
* Fixed **This page couldn't load** for administrators of a tenant that has no organization yet: they now see the tenant portal.
* Fixed members being told that a model isn't available to them when Claude for Government briefly couldn't check their seat tier: they now get a temporary error that their app retries.
* Fixed lists on the **Config** page adding a removed entry back on **Save changes** when its text was still in the entry box.
* Fixed a held Enter on a **Remove** button removing several entries from Claude Code's connector, plugin source, and hook lists on the **Config** page.
* Fixed Compliance API requests failing with `cursor not found` when `before_id` or `after_id` names an event that is no longer stored or is outside the request's time range.
* Fixed the confirmation for a sign-in rule change wrongly saying that moving people revokes their API keys. [Admin API keys](/docs/government/org-admin/admin-api-keys) aren't tied to the person who created them, so they keep working.
* Changed connecting single sign-on for the first time: your tenant now needs at least one tenant administrator whose address is at a verified domain. Once single sign-on is connected, the last such administrator can't be removed.
* Changed [emailed sign-in links](/docs/government/tenant-admin/identity-and-access#emailed-sign-in-link) for agencies that are new to Claude for Government: verifying your first domain no longer cuts off the administrator who is setting the tenant up.
* Changed the subject of the sign-in link email to end with your tenant's name.
* Changed the tenant portal's **Admins** page: tenant administrators can now make any active member a tenant administrator without first making them an Owner.
* Removed the [lock](/docs/government/config/overview#locks) option from an organization's group settings on the **Config** page, except on the **Allowed connectors**, **Approved plugin sources**, and **Blocked plugin sources** lists. Values and locks that you already saved stay as they are, and you can still remove a saved lock.
* Added a limit on plugin uploads sent at the same time: past it, an upload is refused right away and can be tried again.
* Changed the [Compliance API](/docs/government/org-admin/compliance-api) so that a request no longer needs a lower time bound: without one, it covers the 30 days the API serves.
* Added a way to [add a tenant administrator by email address](/docs/government/tenant-admin/admins#adding-a-tenant-administrator) until single sign-on is connected.
* Added an email that tells a tenant's administrators when one of them adds or removes a tenant administrator.
* Added limits on how often tenant administrators can be added or removed: past a limit, nothing changes and the **Admins** page says when to try again.
* Added a warning, before you remove someone's Primary Owner role, that routing rules can then move them to another organization.
* Added diagonal lines to output tokens in the **Token usage** chart on the **Analytics** page, so that input and output tokens can be told apart without relying on color.
* Improved the [**Readiness**](/docs/government/org-admin/readiness) page: each step under **Also review** now says why it is listed, and the page flags a product whose settings leave members nothing to use, and a seat tier whose members have no model to pick.
* Improved search on the **Config** page: it also finds a setting by its choices and by related terms.

**2026.11.17.1**

* (breaking) Changed the Code tab in Claude Desktop to need [version 3.1623.4](/docs/cowork/changelog#v3-1623-4) or later: on an older version, members see **This version of Claude Desktop is too old for the Code tab** until they update the app. Chat and Cowork aren't affected.
* Changed the longest **Session idle timeout** that a tenant administrator can set from 96 hours to 28 days (40,320 minutes): a value above 96 hours that is already saved now takes effect, up to 28 days.
* Changed the tenant portal's **Seats** page and an organization's **Billing** page to show the most seats the organization can have on each seat tier.
* Changed the **Billing** page of an organization that uses another organization's billing account: only tenant administrators now see which organization owns the account.
* Added [**Export and import between computers**](/docs/government/config/settings#export-and-import-between-computers), a Config page setting that is off by default: it lets members [move their Claude Desktop data to another computer](/docs/government/desktop/import#move-your-data-to-another-computer) in a zip file, on [Claude Desktop 6.6395.0](/docs/cowork/changelog#v6-6395-0) or later.
* Added [**Design in Claude Desktop**](/docs/government/config/settings#design-in-claude-desktop) and [**Slides in Claude Desktop**](/docs/government/config/settings#slides-in-claude-desktop), in beta, two Config page settings that are off by default: they let members [make designs and slide decks with Claude](/docs/government/desktop/design-and-slides).
* Added a confirmation after you save, create, or delete a seat tier.
* Improved the error shown when an action needs an Owner of the organization: it now says so and suggests asking an Owner for help.
* Fixed the **Config** page silently dropping a list entry that was typed but not added, or a connector header line not written as `Name: Value`; it now stops and says what to correct.
* Fixed a held Backspace removing several entries from a list on the **Config** page.

**2026.11.13.1**

* Added a way for a Primary Owner or tenant administrator to make a member an Owner when group mappings make them a User. The Compliance API's `user.role_changed` activity then carries `owner_pinned: true`.
* Changed the **Users** page: Owners can't choose **Owner** where group mappings would undo it, and other role and seat tier choices that mappings may undo are marked.
* Changed Claude Desktop 4.16336.0 through 5.1231.2 to hide its notices about deprecated settings, including device profile settings, until the last day each setting works.
* Added a **Deactivated** badge on the tenant portal's **Admins** page for administrators whose accounts are deactivated.
* Added a confirmation before you withdraw a domain claim.
* Fixed members staying locked out after their organization was deactivated: if a provisioning rule places them in another organization, directory sync now moves them there and reactivates them.
* Fixed the spend caps and seats forms undoing another administrator's newer change when saved from a page opened earlier: the save now stops and asks you to reload.
* Fixed the import from Claude for Government Web failing on a very large project document: on Claude Desktop 4.29.0 or later, a document too large to import is left out, a "Not imported:" chat tells the member, and the Compliance API's `user.web_data_export_completed` activity counts it in `left_out_docs_too_large`.
* Fixed raw JSON showing when an app's sign-in link was opened again after sign-in: a page now says the link was already used.
* Fixed organization and member pickers showing only the last search's results when reopened, and **Verify now** showing an error for a domain that was already verified.
* Fixed an error when saving a seat tier whose name is only a number, such as 2026.

**2026.11.12.1**

* (breaking) Changed the directory sync (SCIM) `/Users` and `/Groups` lists to return at most 1,000 records per request, even when no `count` is sent.
* (breaking) Changed the minimum version of the Claude Code command-line tool that the gateway accepts to 2.1.308: members on an older version can't send messages until they update, except in sessions signed in through Claude Desktop.
* Changed who can create an [Admin API key](/docs/government/org-admin/admin-api-keys) that reads **Usage and cost reports**: any Owner or Primary Owner of the organization can, and so can a tenant administrator acting as an Owner there.
* Changed **Add organization** in the tenant portal: **Primary Owner email** is now optional, and tenant administrators who leave it blank manage the new organization themselves.
* Changed low-credit emails: for an organization with no Owner or Primary Owner, they now go to the tenant's administrators, and the Compliance API's `spend_alert.delivered` activity carries `recipient_scope: tenant_admins`.
* Added the ability for tenant administrators to change a Primary Owner's seat tier, unless the organization manages its own billing account. The Compliance API's `user.seat_tier_changed` activity carries `by_tenant_admin: true` when a tenant administrator who isn't one of the organization's Primary Owners makes the change.
* Added an email to tenant administrators when Anthropic staff add a tenant administrator, add a Primary Owner, or reactivate an organization.
* Changed the Compliance API and the Analytics API to answer a call to an address that doesn't exist with a `404` that names the right addresses.
* Improved the Analytics API's error message when `starting_at` or `ending_at` is a date without a time.
* Changed directory sync (SCIM) `/Users` responses to leave out `groups`; group membership and group mappings are unaffected.

**2026.11.10.2**

* Fixed the **Role** and **Seat tier** pickers on the Users page saving a new choice when you typed a character while the list was closed.
* Changed the organization admin portal's **Compliance API** page to [**Admin API keys**](/docs/government/org-admin/admin-api-keys): existing keys keep working, and keys created there now start with a different prefix.
* Updated single sign-on in the tenant portal: the confirmation before you change a connection now warns of more ways members can lose access, and the SAML form keeps the metadata and attribute names you entered when a save is refused.
* Improved the accessibility of the Admin Console for keyboard and screen reader users, and made chart legends on the Analytics page easier to read.
* Added fields to Compliance API activities: `scopes` on `api_key.created` says what the key can read, and `api_key_id`, `name`, and `partial_key_hint` on `api_key.revoked` say which key it was; when Anthropic revokes a key, `reason` is `anthropic_revoke` and `detail` says why.
* Added the [Analytics API](/docs/government/org-admin/analytics-api), in beta, which returns an organization's usage and estimated cost down to each member, with names and email addresses. It is off until an owner or tenant administrator turns on **Analytics API** under Config > Admin Console.

**2026.11.10.1**

* (breaking) Changed **Bypass-permissions mode** (Config > Integrations) to apply to Claude Desktop 1.46388.1 or later in every organization, not only those whose Config page has a **Claude Code** section. It is **Blocked** by default, so members it newly covers are asked to restart and can't use the mode until an admin sets it to **Allowed**.
* (breaking) Changed the Admin Console to accept only plain numbers (`1000`, not `1e3`) in settings, seats, and seat tiers, and to show an error under a number that is out of range, even one saved earlier. An error on a saved number changes nothing for members.
* (breaking) Removed the `/gateway-api/bootstrap` address: a device whose `bootstrapUrl` ends in it now gets no settings, so use the [documented address](/docs/government/deploy-desktop/configure#the-bootstrap-address), which ends in `/gateway-api/user/bootstrap`.
* Changed the import from Claude for Government Web on Claude Desktop 4.29.0 or later: a chat or project too large to import is left out instead of failing the whole import, and a "Not imported:" chat tells the member to contact their administrator. The Compliance API's `user.web_data_export_completed` activity counts these in `left_out_conversations_and_projects_too_large`.
* Improved the reliability of the import from Claude for Government Web for members with many files or pasted texts; a member whose import stopped can run it again.
* Changed spend alerts (banner and email) to say how much credit is left instead of how much was used.
* Added a note beside the credit balance on the organization's **Billing** and **Analytics** pages that says, from 30 days before credit expires, how much expires and when.
* Fixed credit that expired unused showing as used on the **Billing** and **Analytics** pages and being counted as spend in spend alerts.
* Changed the **By product** table on the Analytics page and the Organization Analytics connector to count Claude Desktop's automatic chat titles and similar background requests under Claude Desktop, not Claude Code; earlier usage keeps its original product.
* Changed the Admin Console to tell screen readers which setup steps and Readiness items are complete or waiting.
* Changed the name Claude Desktop shows for its connection from "Gateway" to "Claude for Government", on Claude Desktop 2.2553.0 or later.

**2026.11.06.1**

* (breaking) Changed the gateway to answer chat and token-count requests with `429` and `Retry-After` when too many very large requests are in progress. Claude Code retries on its own.
* (breaking) Changed Admin Console requests other than plugin uploads to be limited to 1 MiB.
* (breaking) Changed the gateway API to answer `414` to a request whose URL is over 8 KiB or whose query string has more than 256 parameters: a longer `actor_ids[]` list on the Compliance API has to be split across requests.
* Changed the Admin Console to accept capital letters in connector names: changing only a connector's capitals can reset members' tool choices for it and ask them to connect again, and Compliance API connector events include a `display_name` field with the typed name when it has capitals.

**2026.11.05.1**

* (breaking) Changed what Claude Desktop opens for members who have **Chat in Claude Desktop**, **Cowork in Claude Desktop**, and **Code in Claude Desktop** all off and no **Claude Desktop home** chosen (**Separate settings** counts as none): Claude Desktop 1.52386.0 or later keeps Cowork on for them until November 9, 2026, 00:00 UTC (November 8 in US time zones, 7 PM Eastern); from then they may be asked to restart, after which it has nothing to open for them, and earlier versions keep Cowork on.
* Changed seating for new members: group mappings now apply at first sign-in for members your directory has already synced with that email, and if the mapped or **New members start here** seat tier is full, a member who signs in gets no seat and directory sync (SCIM) doesn't add or re-enable the member.
* Changed imports from Claude for Government Web into Claude Desktop to leave out uploaded files whose names end in `.wfm`, which a network filter may block: the chats and projects that held them still import, without those files.
* Added a notice to **Claude Desktop home** in the Admin Console: from November 10, 2026, on Claude Desktop 4.29.0 or later, turning off **Chat in Claude Desktop** or **Advanced file analysis in Chat** has no effect for members who have Cowork.
* Added **New members start here** to Anthropic-managed seat tiers: while it is on, new members in no mapped group start on that tier or get no seat.

**2026.11.04.1**

* Changed the pages after the U.S. Government notice: a second click by a member already signed in, and a sign-in with no page to return to, now open the member's start page in the Admin Console.
* Changed the Admin Console's confirmation for adding a group mapping to warn that members already on an Anthropic-managed seat tier who are not in a mapped group may be moved to a different seat tier when a group is first mapped to it, and to give the group's size as "this group has N members".
* Changed the API to end a long response when the client stops reading it for 30 seconds.

**2026.11.03.1**

* Fixed the most-used links to Claude for Government Web pages, such as saved chats, showing "Page not found" in the Admin Console: they now lead to the Admin Console's start page.
* Fixed the setup wizards' Seat tiers step telling a tenant admin who belongs to no organization that Anthropic manages the organization's seat tiers when the organization can edit them.
* (breaking) Changed the Admin Console's Group mappings page to refuse a seat tier that allows no models or has a \$0 spend limit, because the group's members could not have used Claude for Government; a mapping that already points at such a seat tier stays.
* Changed the minimum version of the Claude Code command-line tool that the gateway accepts to 2.1.274: members on an older version are asked to update before they can send messages.
* Changed how Claude Desktop and Claude Code connect to web search: Claude Desktop asks members with web search on to relaunch once after this release, and after **Sign out everywhere** a relaunch brings web search back; if a firewall or secure web gateway rule allows web search by URL path, add your Claude for Government address followed by `/gateway-api/mcp/web-search` to that rule.
* Changed active user counts on the Analytics page and in the Organization Analytics connector to count a member only when Claude answered at least one of their requests in the period: opening Claude Desktop without sending a message no longer counts, and past periods are counted the same way.
* Improved how quickly directory sync (SCIM) creates accounts for new members and restores members who return, in tenants with a large directory.
* Added a confirmation on the Config pages before a save turns off Chat, Advanced file analysis, or Cowork in Claude Desktop for members who have them.
* Added a confirmation before a save changes or replaces a connected identity provider on the tenant portal's Identity and access page and in the setup wizard.

**2026.11.02.3**

* Fixed **Reset usage limits** being refused for seven days after a member moved off an Anthropic-managed seat tier.
* Fixed the seat tier delete dialog refusing a name with a doubled space when typed as shown, and closing on Escape or a click outside while the deletion was still running.
* Added confirmations in the Admin Console before saves that can change members' access or seat tiers: turning a product off, setting a \$0 spend cap, some seat tier changes, adding a group-to-seat-tier mapping or a provisioning rule for a directory group, and changing a directory group's priority.

**2026.11.02.2**

* Improved sign-in speed for existing members while a directory sync restores a deactivated member.

**2026.11.02.1**

* Removed browser access to Claude for Government Web, including its sign-in page and saved links to chats: your agency's Claude for Government address now opens the web portal.
* Updated directory sync: a seat tier or role set by an admin against a group mapping usually returns to the mapped value sooner, except a primary owner role; if the mapped seat tier has no free seat, the member stays on the tier an admin set, and a member waiting for a seat can take the seat they left.
* Improved how quickly changes to routing rules and group mappings take effect for members in tenants that sync a large directory with SCIM.

**2026.10.30.1**

* Changed **Claude Desktop home** under Config to ask in more cases before a save or a reset turns on Chat, Advanced file analysis, or Cowork.

**2026.10.28.1**

* Fixed directory sync not moving a member to another organization when one of their groups is mapped there to a self-managed seat tier with no seat limit; members it left behind move at the next directory sync that includes them.

**2026.10.23.2**

* Changed directory sync (SCIM) to use your directory group order when choosing a seat tier: a member in several mapped groups gets the tier of the highest group, so some members may change seat tier.
* Fixed new directory groups sometimes taking priority over existing ones: new groups now go to the bottom of the list.

**2026.10.23.1**

* Improved links and search on the Config page: the setting you open is outlined, and a link moves keyboard focus to it.

**2026.10.22.1**

* Added the **Check for updates on releases.claude.com** setting under Config > Compliance and telemetry for networks that block `api.anthropic.com`; it is off by default and needs Claude Desktop 1.26832.0 or later.

**2026.10.21.2**

* Changed directory sync (SCIM) so existing members can move to their provisioning rule's organization without signing in first; the move signs them out and resets their role and seat tier.

**2026.10.21.1**

* Fixed the tenant portal's Identity and access page so that it says its SCIM details couldn't load instead of looking as if SCIM had never been set up.
* (breaking) Changed **Claude Desktop home** where a setting enforced at a higher level conflicts with the choice: members on Claude Desktop 1.52386.0 or later may lose Chat, Advanced file analysis or Cowork after a required relaunch.
* Changed Claude Desktop for members who have **Chat in Claude Desktop** on, **Cowork in Claude Desktop** off, and no **Claude Desktop home** chosen: from November 9, 2026 (UTC), they may be asked to relaunch and then see the new home screen, still without Cowork.
* Changed the Code tab in Claude Desktop to ask the member before each command Claude runs in its Terminal panel, even in bypass-permissions or Auto mode, while **Blocked shell commands** lists any command.
* Improved directory sync (SCIM) so that one tenant's very large sync no longer holds up directory changes in other tenants.
* Added a **Chat only** choice to the **Claude Desktop home** setting on the Config pages, which gives members Chat without Advanced file analysis or Cowork; with this choice the new home screen shows on Claude Desktop 2.2553.0 or later.

**2026.10.18.1**

* Changed the scope bar dropdown on the Config pages to list **A directory group** before any group has synced.
* Changed the browser page at the end of app sign-in to tell a member with no seat that an administrator has to assign one.

**2026.10.14.2**

* Added **Callback port** and **Callback host** to the **OAuth (pre-registered app)** option for connectors under Config > Integrations, for sign-in providers that accept the redirect only on a registered port or host; the Compliance API records both.

**2026.10.14.1**

* Fixed sign-in sending some tenants' members to a page that does not exist when single sign-on had never been connected: sign-in now shows a message instead, and the tenant portal's Identity and access page shows single sign-on as Not configured.
* Fixed the seat tier form losing what was typed in Name and Sort order when a save was refused.
* Changed the Compliance API to return only the most recent 30 days of activity; requests reaching further back succeed and return only events from the last 30 days.
* Changed the error for a chat or token-count request that is over the size limit for a single request: it is now a 413 `request_too_large` error whose "Request too large" message says to start a new conversation or send fewer or smaller attachments.
* Changed the tenant Config page to make a tenant admin choose whether organizations may set their own value the first time they set **Telemetry endpoint**, **Telemetry headers**, or **Connectors**; **Connectors** didn't offer this choice before.
* Added a **Default model** setting to seat tiers, with an **Always start with the default model** option that needs Claude Desktop 2.110.0 or later; seat tier create and update activities from the Compliance API include both settings.
* Added the **Scheduled tasks** setting under Config > Product availability, on by default; turning it off stops scheduled tasks in Cowork and Code on Claude Desktop 2.110.0 or later.

**2026.10.07.1**

* Improved screen reader support for the seat tier picker on the Admin Console's Users page.
* Changed usage limits, spend caps and usage pages to count requests with long prompts at a model's higher price for them, where a model has one.
* Added the **Terminal panel tools** setting under Integrations, which lets Claude run commands in the Code tab's Terminal panel and open, list or stop its tabs; it is on by default and off while Shell commands is off.

**2026.10.02.1**

* Changed the tenant portal's Seats and Billing pages and its billing-account picker to list billing accounts A to Z by name.
* Added an **Open Claude Desktop** button to the Account tab of the web portal: it opens Claude Desktop on the member's computer, and shows for members who have a seat tier and have Claude Desktop turned on.

**2026.10.01.1**

* Added a **New members start here** option to self-managed seat tiers, so you can pick the tier new members start on.

**2026.09.30.1**

* Fixed the Config page describing an empty **Restart deadline for configuration changes** as 1 hour; an empty field uses Claude Desktop's default, which is 24 hours on up-to-date versions.
* Changed the Config page's Product availability rows to read "Coming soon" for a product Anthropic has not yet made available to your tenant, instead of showing a switch that could be turned on without effect.
* Changed Claude Desktop's Claude for Government Web import banner so that it can come back a few days after a member skips it, until they run the import or have skipped it a few times; this needs Claude Desktop 2.16120.0 or later.
* Improved the User email addresses pages in the organization portal and the tenant portal: a list of more than 450 addresses is shown in parts of up to 450, each with its own Copy button.
* Added the `People.Read`, `Team.ReadBasic.All` and `Channel.ReadBasic.All` permissions to the Microsoft 365 connector's **Read access** list under Config > Integrations, which let Claude search for people and list a member's teams and channels; they require Claude Desktop 1.32885.1 or later.

**2026.09.29.1**

* Changed directory sync so that a member who leaves a group mapped to a self-managed seat tier with no seat limit keeps that seat tier until another group's mapping or an admin moves them.
* Added the ability for tenant administrators to grant and remove the Primary Owner role in an organization that doesn't manage its own billing account.
* Added a **Copy user email addresses** button to the tenant portal's Organizations page: it opens a page where tenant admins can copy the email addresses of everyone in the tenant who has not been deactivated, all together or one organization at a time.
* Added **Move up**, **Move down**, **Move to top**, and **Move to bottom** to each sign-in rule, provisioning rule, and directory group row in the tenant portal, so they can be reordered without dragging.

**2026.09.25.1**

* Added the **Block reads outside workspace folders** setting under Sessions and access, which stops Claude's file tools in a Claude Desktop Code session from reading outside its project folder and the Allowed workspace folders.

**2026.09.24.2**

* Fixed the keyboard focus outline on scrollable tables in the Admin Console being hard to see.
* Improved Plugins, Connectors, and Analytics in the Admin Console so that a failed load shows one consistent notice with a Try again button.
* Added the **Show the Claude for Government Web import banner** setting under Config > Appearance: for organizations linked to Claude for Government Web, Claude Desktop 2.9939.2 or later shows members a banner inviting them to bring over their chats and projects.

**2026.09.24.1**

* Fixed the person search on the Compare config page so you can change or clear the person after picking one.
* Added **Role** and **Seat tier** filters to the Users page, so you can find an organization's Owners without paging through everyone.
* Added an email to a tenant's admins when Anthropic staff change the tenant's registered domains, listing the domains before and after the change.

**2026.09.22.1**

* Fixed members whose browser sign-in is refused, for example because their account was deactivated, seeing an "Invalid redirect uri" error instead of the page that explains why they can't sign in.
* Changed web sign-in for tenant administrators and Primary Owners: the **Choose sign-in** page is gone, **Email me a sign-in link** is now under the form where you enter your work email, and **Continue** takes you straight to single sign-on when your tenant has it set up.
* Changed sign-in for Claude Desktop: signing in right after another app sign-in in the same browser now goes through your identity provider, and you may be asked which account to use.
* Changed the model picker in Claude Desktop: a model that needs a newer version of the app no longer appears until the app is updated.
* Updated the device sign-in approval page to name the application that asked to sign in and to warn when the request came from a different network address than your browser.
* Updated the **Require approval for each command** and **Require approval for each fetch** help text on the Config page: with these settings off, Chat and Cowork fetch pages and run shell commands without asking, which for Chat's shell commands is new since Claude Desktop 2.110.0.
* Improved what a browser sign-in shows when it expires or is not completed: a page that says what happened and where to sign in again, instead of a line of error text.
* Improved how the Admin Console handles brief faults: a page, or part of one, that can't load now says so and offers a way to try again.
* Added a confirmation step before revoking a SCIM token, deleting a connector or removing a group mapping in the Admin Console.
* Added the **Let members add their own connectors** setting under Config > Integrations at the tenant, organization, and group levels, off by default; turning it on lets members add connectors of their own in Claude Desktop.
* Added a **Copy user email addresses** button to the Users page: it opens a page where organization owners and tenant admins can copy the email addresses of everyone in an organization who has not been deactivated, separated by commas or, for Outlook, by semicolons.

**2026.09.16.1**

* Fixed members not being reactivated after they are re-enabled in your identity provider.
* Changed SCIM provisioning to reject requests to deactivate an organization's primary owner or a tenant's last admin until ownership is transferred or another admin is added.
* Changed SCIM provisioning to return an error that says what to do first when an identity provider deactivates or changes the email address of a member who is not yet linked to their directory entry.
* Changed sign-in for accounts outside any organization that still held a Primary Owner role without being a tenant admin: they now sign in like any other member.
* Changed sign-in: a network that starts sign-ins unusually fast is briefly told to try again.
* Added a check of the Issuer against what your identity provider publishes when you save OIDC single sign-on.
* Added a Test sign-in button to the Single sign-on settings on the tenant portal's Identity and access page, so a tenant admin can check their own sign-in through their identity provider.
* Added **Sign out everywhere** to each member's row menu on the Users page, which ends all of that member's sessions; the Compliance API records it as `user.sessions_revoked`.
* Added the option to enforce settings whose values are hidden after saving, such as Telemetry headers, from the Admin Console.
* Added the **Claude Desktop home** setting on the Config page, which sets Chat, Advanced file analysis, and Cowork in Claude Desktop together. It needs Claude Desktop 1.52386.0 or later.

**2026.09.15.1**

* Fixed directory provisioning (SCIM) rejecting some of the user updates that Microsoft Entra ID sends by default.
* Changed what removing a tenant admin does for someone who is not yet in an organization: they can no longer request an emailed sign-in link and are placed by the sign-in routing rules at their next single sign-on, like any other member.
* Changed where Claude Desktop looks for Anthropic's published model catalog (model names, descriptions and effort options): starting with the first Claude Desktop release that supports the setting, the app asks your Claude for Government host for it instead of `downloads.claude.ai`, and keeps using the catalog it already has when the host has no copy.
* Improved how service updates are applied so that answers still being generated when an update begins have longer to finish.
* Added more checks of your identity provider's signing certificate when you save SAML single sign-on.
* Added the "Let members create skills" setting under Config > Integrations, on by default: turning it off stops members from creating or uploading skills of their own in Claude Desktop.

**2026.09.11.1**

* (breaking) Changed the **Telemetry endpoint** setting on the Config page to check its host name more strictly when you save; an address that is already saved stays until the setting is next changed.
* Changed plugin uploads to ask for the Runs code confirmation when a plugin's `settings.json` sets anything other than its default agent or a `$schema` reference, such as a status line.
* Added tenant-level Compliance API keys: tenant administrators can create, list, and revoke them on the tenant portal's **Compliance API keys** page under Settings, and a tenant-level key returns the events of every organization in the tenant together with tenant-level activity.
* Improved accessibility in the Admin Console for people who use the operating system's reduce motion setting or a screen reader.

**2026.09.10.1**

* Fixed importing Claude for Government Web chats into Claude Desktop failing with "This account doesn't match your organization" for members of tenants that use directory provisioning (SCIM) now but did not on Claude for Government Web.
* Added the "Let members add plugin marketplaces" and "Let members add their own plugins" settings under Config > Integrations at the tenant, organization, and group levels, both off by default: members on Claude Desktop 1.37937.0 or later can no longer add plugin marketplaces or their own plugins unless an admin turns these on, while marketplaces and plugins they already added keep working.
* Changed the "Claude Code" and "Claude for Microsoft 365" switches under Config > Product availability so that turning a product off takes effect at once for members already signed in to it, instead of waiting for the product to re-read its settings; a member who signs in to Claude for Microsoft 365 while it is off is now told so on the sign-in page.
* Added the "IPv6 in the sandbox" setting under Config > Access and models at the tenant, organization, and group levels, off by default: when it is on, Claude Desktop on macOS and Windows lets tools in its sandbox reach IPv6-only hosts during Cowork tasks, which takes effect once a Claude Desktop release that supports the setting is available.

**2026.09.09.1**

* Changed how the "Telemetry headers" setting and your connectors are delivered to Claude Desktop, ahead of Claude Desktop retiring the older formats: nothing changes in your settings or for members, and the notice about deprecated configuration fields that Claude Desktop 1.40609.0 or later can show no longer lists them.

**2026.09.08.1**

* Fixed web fetch failing in Claude Desktop's Code sessions on networks that block `api.anthropic.com`: sessions no longer contact that host before fetching a page, which takes effect on Claude Desktop 1.37937.0 or later after a restart.
* Fixed the sign-in page Claude Desktop opens in the browser showing an error instead of a field to enter the code when it is opened without a code or with an expired one.

**2026.09.04.1**

* Changed the limit on a member's active app sign-ins from 3 shared across the Claude apps to 6 in each app: a new sign-in over the limit now signs out the one closest to expiring instead of the oldest.

**2026.09.03.1**

* Fixed Admin Console pages sometimes loading part light and part dark when your computer is set to dark mode, which made some text hard to read.
* Improved the Admin Console for tenant admins who manage several organizations: every page shows which organization or tenant your changes apply to.

**2026.09.02.1**

* Fixed the Sessions page under Account showing every app sign-in as "Desktop app": each sign-in now names its app, or reads "Claude app" when the app is not known.
* (breaking) Changed the "Telemetry endpoint" setting under Config > Compliance and telemetry to refuse an address products can't use, such as one with a password or a `?` query; an address you already saved is checked only when you next change the setting.
* (breaking) Changed the "Telemetry resource attributes" setting under Config > Compliance and telemetry to refuse a value longer than 255 bytes, where a space or an accented letter counts as three or more bytes; values you already saved are checked only when you next change the setting.
* (breaking) Changed the "Advanced file analysis in Chat" setting under Config > Product availability to apply only on Claude Desktop 1.14271.0 or later; on 1.13576.0, the only earlier version with this feature, it is off until the app is updated.

**2026.08.28.1**

* Improved screen reader and keyboard support in the Admin Console: actions such as revoking a key or saving seats now announce their result, and keyboard focus returns to the control you used instead of being lost.
* Changed the main button on the sign-in pages to a dark button with a white label so it is easier to read; the page an emailed sign-in link opens now announces its result to screen readers.
* Added the "Restart deadline for configuration changes" setting under Config > Compliance and telemetry: it sets how long members can keep working after a settings change before Claude Desktop requires the restart that applies it, and takes effect on Claude Desktop 1.40609.0 or later.
* Added a search box to the Config page that finds a setting by its name or description and takes you to it.

**2026.08.26.1**

* Fixed members on the default 24-hour "Session idle timeout" being signed out a day after signing in even when they had kept using Claude; the timeout now counts from a member's last activity.
* Improved screen reader support in the Admin Console: dialog options, repeated buttons, and usage meters are announced with distinct names, every page has its own browser title, and the setup wizards move keyboard focus to the new step's heading when you change steps.
* Changed the "Session idle timeout" setting so a tenant admin can set it as high as 96 hours (5,760 minutes); the default is still 24 hours. A tenant value above 24 hours saved earlier, which was ignored until this release, now applies, up to 96 hours.
* Added connector management to the Group configuration pages: tenant admins and organization owners can add connectors for one directory group or override inherited ones, and these changes appear as new activity types in the Compliance API feed.

**2026.08.25.2**

* Fixed adding a plugin or marketplace under Config > Integrations > Plugins failing with "Something went wrong" for all but the smallest zip files.
* Added text alternatives to the charts on the Admin Console's Analytics page: screen readers announce each chart by name and can read its plotted values as a table.

**2026.08.25.1**

* Fixed the "By product" table on the Analytics page counting Claude for Microsoft 365 activity as "Unknown".

**2026.08.24.1**

* Fixed Admin Console pages cutting off setting names, values, and buttons at high browser zoom or in narrow windows; content now wraps instead of scrolling sideways.
* Added two settings under Config > Compliance and telemetry: "Application event level (Claude Desktop)" chooses how much of Claude Desktop's application event log goes to your telemetry collector, and "Telemetry resource attributes (Claude Desktop)" adds your own labels to every record.