# Moving from Claude for Government Web
Source: https://claude.com/docs/government/moving-from-web

Find answers to the questions agencies ask most often when moving from Claude for Government Web to Claude Desktop.

> **Who this is for:** Administrators and IT staff at an agency that used Claude for Government Web (the web app) and is moving its users to Claude Desktop connected to Claude for Government. If you use Claude but don't administer it, see [Import your data from Claude for Government Web](/docs/government/desktop/import) instead.

This page answers the questions that only come up during the move and links each one to the page with the detail. For anything specific to your agency's agreement, contact your Anthropic representative.

## What the move involves

* **Can users still open the web app?** No, Claude for Government Web is retired. Users can still [run the import](/docs/government/desktop/import).
* **Do users need the Claude Desktop app?** Yes. After the move, people use Claude in the Claude Desktop app (Chat, Cowork, and Code), which your IT team deploys, and use the browser only to sign in, view [their account](/docs/government/account/overview), and administer. See [Connect Claude Desktop to Claude for Government](/docs/government/deploy-desktop/configure).
* **What changes for users?** They work in the Claude Desktop app instead of a browser, and conversations, projects, and files are stored on each user's device, so projects aren't shared between people. Administrators can still give everyone in the tenant or in one organization the same skills by adding them as a plugin in the admin portal. See [Data storage and retention](/docs/government/security/security-and-data-handling#data-storage-and-retention), [Chat and Cowork differences](/docs/government/security/security-and-data-handling#chat-and-cowork-differences), and [Skills for administrators](/docs/government/desktop/skills#skills-for-administrators). For a team that used a shared project, see [Replace shared projects from Claude for Government Web](/docs/government/replace-shared-projects).
* **Does anything carry over from the web app?** Each user can copy their own conversations and projects with the [Claude for Government Web import](/docs/government/desktop/import). Roles and administrative settings aren't copied from the web app, so your administrators set up the admin portal themselves, starting with the [setup wizard](/docs/government/tenant-admin/setup-wizard).
* **Do Compliance API keys carry over from the web app?** No. Create a new key in the admin portal and point your SIEM or log tool at the new address. A tool left on the old address misses new events and may show no error. Event types and request parameters also differ from the web app's. See [Compliance API](/docs/government/org-admin/compliance-api).
* **Can the web app's application be deleted from your identity provider?** Check the **Single sign-on** card on [Identity and access](/docs/government/tenant-admin/identity-and-access#single-sign-on) first. If the card's **Redirect URI / ACS URL** appears in that application, Claude for Government signs people in through it. If the application is deleted, single sign-on stops for everyone, and removing users from it can stop theirs.
* **What does each user do?** Install or receive Claude Desktop, choose **Sign in with your organization**, and optionally [run the import](/docs/government/desktop/import).

## First sign-ins and the admin portal

* **Where is the admin portal?** In the browser, at your Claude for Government address followed by `/gateway`, not in the Claude Desktop app. See [The three views](/docs/government/overview#the-three-views) for which view each role opens.
* **How does the first administrator sign in, before single sign-on is connected?** On the sign-in page at your Claude for Government address followed by `/gateway`, which can email them a single-use sign-in link. See [Tenant setup wizard](/docs/government/tenant-admin/setup-wizard).
* **How are user accounts created?** At each person's first sign-in through a routing rule, or ahead of time through SCIM. See [Routing rules](/docs/government/tenant-admin/identity-and-access#routing-rules) and [How seats are assigned automatically](/docs/government/org-admin/seats#how-seats-are-assigned-automatically).
* **Single sign-on works, but users are told they haven't been added to an organization.** A routing rule must cover them. See [Routing rules](/docs/government/tenant-admin/identity-and-access#routing-rules) and the [Readiness](/docs/government/tenant-admin/readiness) page.

## Deployment and network

* **Is this a separate government app?** No, it's the same Claude Desktop app used everywhere. Managed settings that your IT team deploys connect it to Claude for Government, and until a device has them, the app shows the regular claude.ai sign-in. See [Deploy to your fleet](/docs/government/deploy-desktop/configure#deploy-to-your-fleet) and [Order of deployment](/docs/government/deploy-desktop/configure#order-of-deployment).
* **Which hosts must the firewall allow, and what if claude.ai is blocked?** See [Network egress, required domains, and proxies](/docs/government/security/security-and-data-handling#network-egress-required-domains-and-proxies) and [Network access](/docs/government/deploy-desktop/configure#network-access).
* **Can Chat be rolled out first and Cowork enabled later?** Yes. See [If some devices are not ready for Cowork](/docs/government/deploy-desktop/windows-checklist#if-some-devices-are-not-ready-for-cowork).

## The Claude for Government Web import

* **How do users bring over their conversations and projects?** Each user runs the import themselves, once their Claude Desktop is [up to date](/docs/government/desktop/import#before-you-begin). See [Import your data from Claude for Government Web](/docs/government/desktop/import).
* **Can administrators remind users to run the import?** Yes. Turn on the [**Show the Claude for Government Web import banner**](/docs/government/config/settings#show-the-claude-for-government-web-import-banner) switch on the **Config** page.
* **Is the import enabled in an organization that you add?** Not always. Move one person into the [new organization](/docs/government/tenant-admin/organizations#after-you-add-an-organization) first, and have them [start an import](/docs/government/desktop/import#run-the-import). If Claude Desktop doesn't offer it, ask your Anthropic representative to enable the import before you move in everyone else. When Anthropic enables it, Claude Desktop asks anyone already in that organization to restart within your [restart deadline](/docs/government/config/settings#restart-deadline-for-configuration-changes).
* **The Import & export page in Claude Desktop says import isn't enabled.** See [Troubleshooting](/docs/government/desktop/import#troubleshooting) on the import page.
* **What comes across, and how does a user redo an import?** See [Things to know](/docs/government/desktop/import#things-to-know) and [Remove an import](/docs/government/desktop/import#remove-an-import).

## Records from the web app

For a legal hold or records request that covers the web app, or to ask how long your agency's data is kept, contact your Anthropic representative.

* **Does Anthropic still have conversations from the web app?** Yes. Anthropic keeps conversations, projects, and files from the web app so that users can [import them](/docs/government/desktop/import).
* **Can administrators export users' conversations from the web app?** No. Each user imports their own after signing in with their work account, so have people import before they leave your agency.
* **Is an import a complete record?** No. It leaves out data such as files that a user added to a colleague's project. See [what the import copies](/docs/government/desktop/import) and [Things to know](/docs/government/desktop/import#things-to-know).
* **Can administrators download the web app's audit events or usage figures?** No. The [Compliance API](/docs/government/org-admin/compliance-api) and the [Analytics](/docs/government/org-admin/analytics) page don't include activity in the web app.

## Other questions

Everything that isn't specific to the move, such as single sign-on, SCIM, seats, usage limits, settings, and connectors, is in the [Claude for Government administrator guide](/docs/government/overview) and the pages listed beside it. Security and compliance reviewers start at [Security and data handling](/docs/government/security/security-and-data-handling). To report a problem, administrators contact their Anthropic representative or use the **Support** link in the admin portal footer, and service status is on [status.claude.com](https://status.claude.com) under Claude for Government.