# Claude for Government administrator guide
Source: https://claude.com/docs/government/overview

Set up and manage Claude for Government for your agency: how tenants, organizations, users, seats, and credits fit together.

> **Who this guide is for:** Administrators who set up and manage Claude for Government for their agency.

This guide covers the portals used to manage Claude for Government: how access, seats, and usage are organized, and who is responsible for each part. Members use Claude in the Claude apps, such as Claude Desktop, that your agency [makes available](/docs/government/config/settings#product-availability). Claude for Government isn't available in the Claude mobile apps.

> [!NOTE]
>
> These cases are covered on other pages:
>
> * **Managing your whole tenant**: see [Tenant administration](/docs/government/tenant-admin/overview)
> * **Managing one organization**: see [Organization administration](/docs/government/org-admin/overview)
> * **Setting up a new tenant**: see [Tenant setup wizard](/docs/government/tenant-admin/setup-wizard)
> * **Checking your own profile, usage, or sessions**: see [Your account](/docs/government/account/overview)
> * **Using Claude Desktop**: see [Video walkthroughs for Claude Desktop](/docs/government/desktop/video-walkthroughs)
> * **Installing Claude Desktop on agency devices**: see [Connect Claude Desktop to Claude for Government](/docs/government/deploy-desktop/configure)
> * **Reviewing security and data handling**: see [Security and data handling](/docs/government/security/security-and-data-handling)

## How your deployment is organized

Claude for Government is organized as a three-level hierarchy:

* **Tenant**: The tenant is the top level, and it represents your agency's overall deployment. The tenant is managed by a short list of [tenant administrators](/docs/government/tenant-admin/admins).
* **Organizations**: An organization is a group of users who share a pool of seats and a set of policies, with its own spend caps. Each organization has its own owners, its own members, its own seat assignments, and its own configuration. The organizations all share the tenant's single sign-on connection, so you configure identity once and every organization uses it.
* **Users**: A user never belongs to more than one organization at a time. Each user has a [role](/docs/government/org-admin/users#understanding-roles), which decides what they can manage, and a [seat tier](/docs/government/org-admin/seat-tiers), which decides which models they can use and how much. A user with no seat tier can sign in and see their account, but they can't send messages to Claude.

You might create one organization for each bureau, office, or program, or you might run the whole agency as a single organization. You would create more when you need any of the following:

* Separate billing accounts so one group's usage never draws down another group's balance
* Separate usage reporting for each bureau or program
* Different product settings, seat tiers, or access rules for different parts of your agency

A **billing account** is where your agency's credits and seats live. Anthropic sets up one or more billing accounts with your agency. Every organization is linked to exactly one billing account. Several organizations can share the same billing account, or each organization can have its own. Tenant administrators divide each billing account's [seat pool](/docs/government/tenant-admin/seats#how-seats-are-organized) among the organizations it funds, and can set per-organization [spend caps](/docs/government/tenant-admin/credits) to control how much any one organization draws from a shared balance.

## The three views

<video aria-label="Video walkthrough: Finding your way around" />

Video: Finding your way around (1 min 39 s). Narrated with an AI-generated voice, with on-screen captions.

[Transcript](/docs/government/video-walkthroughs#finding-your-way-around)

Open the portal in a browser at your agency's Claude for Government address followed by `/gateway`. Which views you can reach depends on your role, and you switch between them using the link in the page footer.

* [**Tenant**](/docs/government/tenant-admin/overview): tenant administrators
* [**Organization admin**](/docs/government/org-admin/overview): organization owners and tenant administrators
* [**Account**](/docs/government/account/overview): everyone

Organization owners land on the organization admin view, and members with no administrative role land on their account view. Tenant administrators reach the tenant view from the **Switch to tenant view** link in the organization admin view's footer.

Being a [tenant administrator](/docs/government/tenant-admin/admins#how-tenant-admin-access-works) is separate from the role you hold inside an organization.

## How people get access

A tenant administrator connects your agency's [single sign-on](/docs/government/tenant-admin/identity-and-access#single-sign-on) and, optionally, [directory provisioning (SCIM)](/docs/government/tenant-admin/identity-and-access#scim-provisioning) on the [Identity and access](/docs/government/tenant-admin/identity-and-access) page. [Routing rules](/docs/government/tenant-admin/identity-and-access#routing-rules) then decide which organization each person joins. A new person who does not match any rule cannot sign in until a rule is added that covers them. A rule change can also move people who already have an account, as described in [When rules move people](/docs/government/tenant-admin/identity-and-access#when-rules-move-people).