# Video walkthroughs for administrators
Source: https://claude.com/docs/government/video-walkthroughs

Watch short narrated walkthroughs of setting up and running Claude for Government for your agency.

> **Who this is for:** Tenant administrators, organization owners, and IT administrators who set up and run Claude for Government. If you use Claude Desktop but don't administer it, see [Video walkthroughs for Claude Desktop](/docs/government/desktop/video-walkthroughs) instead.

Each video is one to three minutes long and narrated, with on-screen captions.

## Admin series

The videos follow the order of a first setup.

### Finding your way around

How a tenant, its organizations, and their users fit together, how administrators sign in to the web portal, and how to move between the admin, tenant, and account views. The portal's links call the account view the user view. Read more: [The three views](/docs/government/overview#the-three-views).

<video aria-label="Video walkthrough: Finding your way around" />

Video: Finding your way around (1 min 39 s). Narrated with an AI-generated voice, with on-screen captions.

> [accordion] Transcript
>
> Your tenant is your agency's deployment. It holds your organizations, and each organization holds users. Tenant administrators manage the tenant, and owners manage their organization.
>
> This video shows the web portal, which you open in a browser. It is separate from Claude Desktop and the other Claude apps, where members use Claude.
>
> In a browser, open your agency's Claude for Government address followed by /gateway, and enter your work email.
>
> Select Continue, and your agency's usual sign-in page opens.
>
> After you sign in, acknowledge the system-use notification.
>
> This is the admin view, where owners manage their organization.
>
> Under People, Users lists each member's role and seat tier.
>
> Under Settings, Readiness shows what is blocking members from using Claude.
>
> The links in the footer switch between views. Select Switch to user view.
>
> The user view shows your own account, usage, and sessions.
>
> Switch to admin view takes you back.
>
> Tenant administrators also get Switch to tenant view.
>
> The tenant view covers every organization. Select an organization's name to open its admin view.
>
> In the tenant view, Readiness shows what is blocking each organization, and where to fix it.
>
> Admins, under Settings, lists the tenant administrators. Keep at least two.

### Verify your domain and connect single sign-on

Claiming and verifying your agency's email domain, then connecting your identity provider with OIDC or SAML in the setup wizard. Read more: [Step 2: Domains](/docs/government/tenant-admin/setup-wizard#step-2-domains) and [Single sign-on](/docs/government/tenant-admin/identity-and-access#single-sign-on).

<video aria-label="Video walkthrough: Verify your domain and connect single sign-on" />

Video: Verify your domain and connect single sign-on (1 min 44 s). Narrated with an AI-generated voice, with on-screen captions.

> [accordion] Transcript
>
> Before your members can sign in, your tenant needs a verified email domain and a connection to your identity provider.
>
> Until single sign-on is connected, tenant administrators sign in with a link sent by email.
>
> Enter your email, select Email me a sign-in link, and open the link from your inbox.
>
> In the tenant view, select Resume setup to open the setup wizard.
>
> On the Domains step, start with the agency domain in your own email address. If it isn't verified yet, enter it and select Claim. The page shows a DNS record to publish.
>
> Your DNS administrator publishes the record. Once it is live, select Verify now.
>
> Next is the Single sign-on step. It shows values for your identity provider. Create an application in your provider, and paste in the ones that apply.
>
> For OIDC, enter your provider's details and select Connect. The connection applies to everyone right away, including you, so select Test sign-in before you sign out.
>
> Administrators keep the emailed link as a fallback. It works for addresses at a verified domain.
>
> If your provider uses SAML instead, paste its metadata XML on the SAML tab.
>
> Sign-in has to start from a Claude app or the web portal, which then sends people to your provider.
>
> New people cannot sign in until a routing rule places them in an organization. That is the wizard's Routing step.

### Organizations, seats, and routing rules

Adding a sign-in routing rule that places new people in the right organization, adding an organization, and giving it seats. Read more: [Routing rules](/docs/government/tenant-admin/identity-and-access#routing-rules).

<video aria-label="Video walkthrough: Organizations, seats, and routing rules" />

Video: Organizations, seats, and routing rules (1 min 37 s). Narrated with an AI-generated voice, with on-screen captions.

> [accordion] Transcript
>
> Routing rules decide which organization people land in. Organizations hold users, seats, and settings.
>
> Marcus, a tenant administrator, signs in and opens the tenant view from the footer.
>
> A new colleague, Rosa, tries to sign in. No routing rule covers Rosa yet, so the page says Almost there.
>
> On Identity and access, the attempt is listed under Rejected sign-ins. Select Test in preview. The preview shows that no rule matches Rosa yet.
>
> Under Sign-in routing, add the first rule. Choose who it covers and which organization they go to, then select Add rule. Rules run top to bottom, and the first match wins.
>
> Run the preview again. The new rule for Operations Bureau now matches.
>
> Rosa signs in again and lands in Operations Bureau.
>
> On Organizations, expand Add organization. Fill in the form, here for Research Office, and choose its billing account. Then select Add.
>
> On Seats, Marcus gives Research Office seats from the billing account's pool, then selects Save.
>
> Research Office also needs a routing rule. To route people by group, use directory sync, which has its own video.

### Directory sync (SCIM) and group mappings

Connecting SCIM provisioning, routing directory groups to organizations, and mapping groups to seat tiers and roles. Read more: [SCIM provisioning](/docs/government/tenant-admin/identity-and-access#scim-provisioning) and [Group mappings](/docs/government/org-admin/provisioning).

<video aria-label="Video walkthrough: Directory sync (SCIM) and group mappings" />

Video: Directory sync (SCIM) and group mappings (1 min 36 s). Narrated with an AI-generated voice, with on-screen captions.

> [accordion] Transcript
>
> Directory sync, also called SCIM provisioning, is optional. It brings in users and groups from your identity provider. You route the groups to organizations, then map them to seat tiers and roles.
>
> In the tenant view, on Identity and access, open SCIM provisioning. Copy the SCIM base URL, then select Generate token.
>
> The token is shown only once. Copy it before you select Done.
>
> In your provider's provisioning settings, paste both values, choose the users and groups to sync, and turn provisioning on.
>
> After the first sync, your groups appear under Directory groups. Synced people not yet linked to an account wait in a list on the same page.
>
> Under Provisioning rules, route groups to organizations. The first match wins, so add the narrower group first.
>
> In an organization's admin view, People now includes Group mappings. Map groups to seat tiers and roles there. For roles, start with a group that holds all your Owners and no one else, and map it to Owner.
>
> On Users, the provisioned members now hold their mapped seat tier and role.
>
> While sync is connected, your directory is the source of truth. A role or seat tier that you set by hand can be overwritten, so make lasting changes in your directory or your group mappings.

### Users, seat tiers, and Readiness for organization owners

Checking the **Readiness** page, assigning seat tiers and roles on the **Users** page, and reviewing the **Tiers** page. Read more: [Organization administration](/docs/government/org-admin/overview).

<video aria-label="Video walkthrough: Organization owners: users, seat tiers, and Readiness" />

Video: Organization owners: users, seat tiers, and Readiness (1 min 48 s). Narrated with an AI-generated voice, with on-screen captions.

> [accordion] Transcript
>
> In an organization, a member's role decides what they can manage, and their seat tier decides which models they can use and how much. Readiness shows what still blocks your members.
>
> Marcus, a Primary Owner, signs in and lands on the organization admin view.
>
> Under Settings, Readiness lists what blocks members. Every required step is done, but one optional item remains, Assign seat tiers to members. Select Open Users.
>
> Users lists every member with their role, seat tier, usage against the five-hour and seven-day limits, and last login.
>
> Wen is Unassigned. Wen can sign in, but Claude Desktop offers no models. Choose a tier from the Seat tier dropdown. The change applies at once, and the models appear the next time Wen starts Claude Desktop.
>
> Roles are User, Owner, and Primary Owner. Keep at least two Primary Owners, so one can always promote a replacement. From Priya's Role dropdown, Marcus chooses Primary Owner.
>
> Tiers lists the seat tiers available to your organization, and your tenant can let you create your own.
>
> Model access comes from the seat tier, never from the role. Tenant administrator is separate from these roles. If directory groups set roles or tiers, change the group in your provider.

### Config essentials

Editing settings on the **Config** page for an organization or for one directory group, turning on web search, reviewing the session idle timeout, and locking a value for every organization from the tenant. Read more: [How Config works](/docs/government/config/overview).

<video aria-label="Video walkthrough: Config essentials" />

Video: Config essentials (1 min 44 s). Narrated with an AI-generated voice, with on-screen captions.

> [accordion] Transcript
>
> Config sets product behavior for the people you manage. The tenant and each organization have the same page, and each level starts from the one above it.
>
> In the admin view, open Config under Settings. The scope bar at the top shows which level you are editing.
>
> Product availability decides which products and features members get. Here the organization turns Code in Claude Desktop off and saves.
>
> To treat one directory group differently, choose it in the scope bar. Here the organization turns Code in Claude Desktop back on for that group and saves. Then choose the organization again in the scope bar.
>
> Under Integrations, Web search is off by default. Turn it on and save, then acknowledge how search works. Require approval for each search stays on, so members approve every search.
>
> Under Sessions and access, Session idle timeout signs out inactive members. Lower levels can only shorten it.
>
> A tenant administrator can lock a value for everyone. In the tenant view, open Config. Under Appearance, turn on the Claude Desktop banner and enter its text. Choose Must use this value, then save.
>
> Back in the organization's Config, the banner is locked and cannot be changed there.
>
> You do not need to push anything. Claude Desktop checks for changes at launch and while it runs, and asks members to restart when a change needs it.

### Connectors and plugins

Setting up the Microsoft 365 connector, adding a connector of your own with a tool policy, and adding a plugin. Read more: [Connectors](/docs/government/connectors/overview) and [Manage plugins and connectors](/docs/government/config/plugins-and-connectors).

<video aria-label="Video walkthrough: Connectors and plugins" />

Video: Connectors and plugins (1 min 45 s). Narrated with an AI-generated voice, with on-screen captions.

> [accordion] Transcript
>
> A connector lets Claude reach another service, such as Microsoft 365 or a system of your own. A plugin packages skills and commands for Claude Desktop.
>
> Microsoft 365 setup starts in Microsoft Entra. An Entra administrator registers an application, approves its permissions, and sends you the tenant ID and the client ID.
>
> On Config, under Integrations, expand Microsoft 365 and paste the two IDs. Keep Azure cloud on Commercial unless your Microsoft tenant is in GCC High or DoD. Check that Access matches what Entra approved, and save.
>
> Members then connect Microsoft 365 in Claude Desktop with their own work account, and Claude reaches only what each member can already open.
>
> For a system of your own, select Add connector on the Connectors card. Name it, enter the server's address, and choose how Claude authenticates.
>
> Discover tools asks the server which tools it offers. If the server cannot be reached from your browser, add tool names by hand on the next step.
>
> Under Apply to, choose the products that receive it, here Claude Desktop only. Under Tool policy, switch off any tool you do not want, then save the connector. Members are still asked before Claude uses an allowed tool.
>
> On the Plugins card, select Add plugins and drop the plugin's file. Check the preview, choose how members get the plugin, and add it.
>
> You do not need to push anything. Claude Desktop picks up the connector and the plugin when it next checks for changes.

### Pilot Claude Desktop on one machine

Connecting one copy of Claude Desktop to Claude for Government with the bootstrap address, signing in, and exporting the configuration for your fleet. Read more: [Configure a single machine](/docs/government/deploy-desktop/configure#configure-a-single-machine).

<video aria-label="Video walkthrough: Pilot Claude Desktop on one machine" />

Video: Pilot Claude Desktop on one machine (1 min 48 s). Narrated with an AI-generated voice, with on-screen captions.

> [accordion] Transcript
>
> A fresh install connects to claude.ai. The bootstrap address points it at Claude for Government. Your agency's settings arrive at sign-in.
>
> First confirm that your test account has a seat tier, the device can reach Claude for Government, and you have administrator rights.
>
> Open the app without signing in. Turn on Developer Mode from the Help menu. Then, from the Developer menu, open Configure Third-Party Inference.
>
> In the configuration window, select Source and enter the bootstrap address. Leave the other settings as they are, and apply the changes.
>
> After the app restarts, choose Sign in with your organization. The app shows a pairing code, and you finish sign-in in your browser.
>
> Go back to Claude. If it asks you to confirm the account, check the email address and select Continue. Then a small window asks to apply settings. Confirm that the address it lists is on your Claude for Government host, and select Allow.
>
> For your fleet, reopen the configuration window, and use Export to make files for your management system.
>
> To check that your agency's settings reach the app, set a short Claude Desktop banner on the Config page. It should appear in the app after sign-in.

### Deploy to your fleet

Delivering the bootstrap address and the settings that keep the app on Claude for Government as device policy, installing the Windows package, enabling the **Virtual Machine Platform** feature that Cowork needs, allowing network access, and deciding on automatic updates. Read more: [Deploy to your fleet](/docs/government/deploy-desktop/configure#deploy-to-your-fleet).

<video aria-label="Video walkthrough: Deploy to your fleet" />

Video: Deploy to your fleet (1 min 26 s). Narrated with an AI-generated voice, with on-screen captions.

> [accordion] Transcript
>
> To deploy Claude Desktop to your fleet, push the required values, listed in the docs, as device policy. On macOS they go in a configuration profile, and on Windows in machine policy. Deliver them before the app, and note they carry no secrets.
>
> On Windows, deploy the MSIX package machine-wide. Anthropic publishes Intune scripts and an offline installer.
>
> Some of the app's features use a virtual machine. Before rollout, enable Virtual Machine Platform on each Windows device, and restart the device. To confirm that a hardware model can run the virtual machine, download the readiness check from the docs and run it on one device.
>
> Allow the app and browsers to reach the hosts listed in the docs.
>
> Decide on updates. If your agency distributes app updates itself, block automatic updates on the Config page, lock the setting, and add the profile key from the docs. Otherwise, leave updates on.
>
> With the configuration delivered first, users land directly on the organization sign-in screen. After a profile change, fully quit and reopen the app.

### Verify a managed device and spot common failures

What a correctly managed device shows, and the usual causes of an empty model picker, a missing organization sign-in, a repeated settings prompt, a blocked Microsoft sign-in, and an expired session. Read more: [Confirm it worked](/docs/government/deploy-desktop/configure#confirm-it-worked) and [Troubleshooting](/docs/government/deploy-desktop/configure#troubleshooting).

<video aria-label="Video walkthrough: Verify a managed device and spot common failures" />

Video: Verify a managed device and spot common failures (1 min 35 s). Narrated with an AI-generated voice, with on-screen captions.

> [accordion] Transcript
>
> On a managed device, check that the sign-in screen offers Sign in with your organization and hides the claude.ai option. A diagnostic report, from the Help menu, shows the configuration that the app loaded.
>
> Sign in as a test user with a seat tier. Send a message. Claude should reply, the model picker should list that user's models, and any banner you set on the Config page should appear.
>
> If the picker is empty, nothing is wrong with the device's configuration. Have an organization owner check the user's seat tier and its models. Then restart Claude Desktop.
>
> If Sign in with your organization is missing, the configuration did not reach the app. Confirm delivery in your management console, check the diagnostic report, fix what you find, then fully quit and reopen the app.
>
> If the app asks to apply settings at every launch, have the user check the Gateway base URL and select Allow only if it is on your Claude for Government host. To stop the prompt across your fleet, deliver the bootstrap address machine-wide.
>
> If sign-in stops at a Microsoft page titled You cannot access this right now, a Conditional Access policy blocked it. Your identity team resolves that. Nothing in the app or the portal changes it.
>
> If the app says Your session has expired, that is expected after the idle timeout your tenant sets. Signing in again reconnects the app.

## Optional features

This video covers a feature that is off until you turn it on.

### Export and import between computers

Turning on the setting that lets members move their Claude Desktop data to another computer, who can turn it on, what members then see, and what to know first. Read more: [Turn on export and import between computers](/docs/government/config/settings#turn-on-export-and-import-between-computers) and [Move your data to another computer](/docs/government/desktop/import#move-your-data-to-another-computer).

<video aria-label="Video walkthrough: Export and import between computers" />

Video: Export and import between computers (1 min 31 s). Narrated with an AI-generated voice, with on-screen captions.

> [accordion] Transcript
>
> You can let members move their Claude Desktop data to a new computer. They export a zip file, then import it there. The file holds data such as chats, Cowork tasks, files, projects, and memory. The setting is off by default.
>
> Open the admin portal in your web browser, not in Claude Desktop, and go to Settings, then Config, then Product availability. Open the setting named Export and import between computers. Turn the switch on, and select Save changes.
>
> A tenant administrator can set it for the whole tenant, and can lock it. An organization owner can set it for their own organization. Either one can set it for a single directory group.
>
> In a member's Claude Desktop, the Import and export page has no Export button while the setting is off. With it on, the button appears.
>
> You do not need to push anything to devices. Claude Desktop checks for changes at launch and while it runs.
>
> Before you turn it on, know that the zip file is not encrypted, and members choose where to save it. The file carries your tenant's ID as a label, and the import checks it against the tenant that the member is signed in to.
>
> Both computers need an up-to-date Claude Desktop and the same operating system. The zip file does not pass through the Claude for Government service.